# Claude Code Plugins

Anthropic's plugins are developed in [claude-plugins-official](https://github.com/anthropics/claude-plugins-official). The `claude-code-plugins` marketplace in this repository still lists them, and installs them from there. The `claude-opus-4-5-migration` plugin has been retired.

## What are Claude Code Plugins?

Claude Code plugins are extensions that enhance Claude Code with custom slash commands, specialized agents, hooks, and MCP servers. Plugins can be shared across projects and teams, providing consistent tooling and workflows.

Learn more in the [official plugins documentation](https://docs.claude.com/en/docs/claude-code/plugins).

## Installation

To use plugins in your own projects:

1. Install Claude Code globally:
```bash
npm install -g @anthropic-ai/claude-code
```

2. Navigate to your project and run Claude Code:
```bash
claude
```

3. Use the `/plugin` command to install plugins from marketplaces, or configure them in your project's `.claude/settings.json`.

For detailed plugin installation and configuration, see the [official documentation](https://docs.claude.com/en/docs/claude-code/plugins).

## Plugin Structure

Each plugin follows the standard Claude Code plugin structure:

```
plugin-name/
├── .claude-plugin/
│   └── plugin.json          # Plugin metadata
├── commands/                # Slash commands (optional)
├── agents/                  # Specialized agents (optional)
├── skills/                  # Agent Skills (optional)
├── hooks/                   # Event handlers (optional)
├── .mcp.json                # External tool configuration (optional)
└── README.md                # Plugin documentation
```

## Contributing

New plugins belong in [claude-plugins-official](https://github.com/anthropics/claude-plugins-official).

## Learn More

- [Claude Code Documentation](https://docs.claude.com/en/docs/claude-code/overview)
- [Plugin System Documentation](https://docs.claude.com/en/docs/claude-code/plugins)
- [Agent SDK Documentation](https://docs.claude.com/en/api/agent-sdk/overview)
